# Productivity Plugin

A productivity plugin primarily designed for [Cowork](https://claude.com/product/cowork), Anthropic's agentic desktop application — though it also works in Claude Code. Task management, workplace memory, and a visual dashboard — Claude learns your people, projects, and terminology so it can act like a colleague, not a chatbot.

## Installation

```
claude plugin marketplace add anthropics/knowledge-work-plugins
claude plugin install productivity@knowledge-work-plugins
```

## What It Does

This plugin gives Claude a persistent understanding of your work:

- **Task management** — A markdown task list (`TASKS.md`) that Claude reads, writes, and executes against. Add tasks naturally, and Claude tracks status, triages stale items, and syncs with external tools.
- **Workplace memory** — A two-tier memory system that teaches Claude your shorthand, people, projects, and terminology. Say "ask todd to do the PSR for oracle" and Claude knows exactly who, what, and which deal.
- **Visual dashboard** — A local HTML file that gives you a board view of your tasks and a live view of what Claude knows about your workplace. Edit from the board or the file — they stay in sync.

## Commands

| Command | What it does |
|---------|--------------|
| `/start` | Initialize tasks + memory, open the dashboard |
| `/update` | Triage stale items, check memory for gaps, sync from external tools if applicable |
| `/update --comprehensive` | Deep scan email, calendar, chat — flag missed todos and suggest new memories |

## Skills

| Skill | Description |
|-------|-------------|
| `memory-management` | Two-tier memory system — CLAUDE.md for working memory, memory/ directory for deep storage |
| `task-management` | Markdown-based task tracking using a shared TASKS.md file |

## Example Workflows

### Getting Started

```
You: /start

Claude: [Creates TASKS.md, CLAUDE.md, memory/ directory, and dashboard.html]
        [Opens the dashboard in your browser]
        [Asks about your role, team, and current priorities to seed memory]
```

### Adding Tasks Naturally

```
You: I need to review the budget proposal for Sarah by Friday,
     draft the Q2 roadmap after syncing with Greg, and follow up
     on the API spec from the Platform team

Claude: [Adds all three tasks to TASKS.md with context]
        [Dashboard updates automatically]
```

### Morning Sync

```
You: /update --comprehensive

Claude: [Scans email, calendar, and chat for new action items]
        [Flags: "Budget proposal review is due tomorrow — still open"]
        [Suggests: "New person mentioned in 3 threads: Jamie Park,
         Design Lead — add to memory?"]
        [Updates stale tasks and fills memory gaps]
```

### Workplace Shorthand

Once memory is populated, Claude decodes your shorthand instantly:

```
You: ask todd to do the PSR for oracle

Claude: "Ask Todd Martinez (Finance lead) to prepare the Pipeline
         Status Report for the Oracle Systems deal ($2.3M, closing Q2)"
```

No clarifying questions. No round trips.

## Data Sources

> If you see unfamiliar placeholders or need to check which tools are connected, see [CONNECTORS.md](CONNECTORS.md).

Connect your communication and project management tools for the best experience. Without them, manage tasks and memory manually.

**Included MCP connections:**
- Chat (Slack) for team context and message scanning
- Email and calendar (Microsoft 365) for action item discovery
- Knowledge base (Notion) for reference documents
- Project tracker (Asana, Linear, Atlassian, monday.com, ClickUp) for task syncing
- Office suite (Microsoft 365) for documents

**Additional options:**
- See [CONNECTORS.md](CONNECTORS.md) for alternative tools in each category
